# claude-desktop-buddy

Claude for macOS and Windows can connect Claude Cowork and Claude Code to
maker devices over BLE, so developers and makers can build hardware that
displays permission prompts, recent messages, and other interactions. We've
been impressed by the creativity of the maker community around Claude -
providing a lightweight, opt-in API is our way of making it easier to build
fun little hardware devices that integrate with Claude.

> **Building your own device?** You don't need any of the code here. See
> **[REFERENCE.md](REFERENCE.md)** for the wire protocol: Nordic UART
> Service UUIDs, JSON schemas, and the folder push transport.

As an example, we built a desk pet on ESP32 that lives off permission
approvals and interaction with Claude. It sleeps when nothing's happening,
wakes when sessions start, gets visibly impatient when an approval prompt is
waiting, and lets you approve or deny right from the device.

<p align="center">
  <img src="docs/device.jpg" alt="M5StickC Plus running the buddy firmware" width="500">
</p>

## Hardware

The firmware targets ESP32 with the Arduino framework. As written, it
depends on the M5StickCPlus library for its display, IMU, and button
drivers—so you'll need that board, or a fork that swaps those drivers for
your own pin layout.

## Flashing

Install
[PlatformIO Core](https://docs.platformio.org/en/latest/core/installation/),
then:

```bash
pio run -t upload
```

If you're starting from a previously-flashed device, wipe it first:

```bash
pio run -t erase && pio run -t upload
```

Once running, you can also wipe everything from the device itself: **hold A
→ settings → reset → factory reset → tap twice**.

## Pairing

To pair your device with Claude, first enable developer mode (**Help →
Troubleshooting → Enable Developer Mode**). Then, open the Hardware Buddy
window in **Developer → Open Hardware Buddy…**, click **Connect**, and pick
your device from the list. macOS will prompt for Bluetooth permission on
first connect; grant it.

<p align="center">
  <img src="docs/menu.png" alt="Developer → Open Hardware Buddy… menu item" width="420">
  <img src="docs/hardware-buddy-window.png" alt="Hardware Buddy window with Connect button and folder drop target" width="420">
</p>

Once paired, the bridge auto-reconnects whenever both sides are awake.

If discovery isn't finding the stick:

- Make sure it's awake (any button press)
- Check the stick's settings menu → bluetooth is on

## Controls

|                         | Normal               | Pet         | Info        | Approval    |
| ----------------------- | -------------------- | ----------- | ----------- | ----------- |
| **A** (front)           | next screen          | next screen | next screen | **approve** |
| **B** (right)           | scroll transcript    | next page   | next page   | **deny**    |
| **Hold A**              | menu                 | menu        | menu        | menu        |
| **Power** (left, short) | toggle screen off    |             |             |             |
| **Power** (left, ~6s)   | hard power off       |             |             |             |
| **Shake**               | dizzy                |             |             | —           |
| **Face-down**           | nap (energy refills) |             |             |             |

The screen auto-powers-off after 30s of no interaction (kept on while an
approval prompt is up). Any button press wakes it.

## ASCII pets

Eighteen pets, each with seven animations (sleep, idle, busy, attention,
celebrate, dizzy, heart). Menu → "next pet" cycles them with a counter.
Choice persists to NVS.

## GIF pets

If you want a custom GIF character instead of an ASCII buddy, drag a
character pack folder onto the drop target in the Hardware Buddy window. The
app streams it over BLE and the stick switches to GIF mode live. **Settings
→ delete char** reverts to ASCII mode.

A character pack is a folder with `manifest.json` and 96px-wide GIFs:

```json
{
  "name": "bufo",
  "colors": {
    "body": "#6B8E23",
    "bg": "#000000",
    "text": "#FFFFFF",
    "textDim": "#808080",
    "ink": "#000000"
  },
  "states": {
    "sleep": "sleep.gif",
    "idle": ["idle_0.gif", "idle_1.gif", "idle_2.gif"],
    "busy": "busy.gif",
    "attention": "attention.gif",
    "celebrate": "celebrate.gif",
    "dizzy": "dizzy.gif",
    "heart": "heart.gif"
  }
}
```

State values can be a single filename or an array. Arrays rotate: each
loop-end advances to the next GIF, useful for an idle activity carousel so
the home screen doesn't loop one clip forever.

GIFs are 96px wide; height up to ~140px stays on a 135×240 portrait screen.
Crop tight to the character — transparent margins waste screen and shrink
the sprite. `tools/prep_character.py` handles the resize: feed it source
GIFs at any sizes and it produces a 96px-wide set where the character is the
same scale in every state.

The whole folder must fit under 1.8MB —
`gifsicle --lossy=80 -O3 --colors 64` typically cuts 40–60%.

See `characters/bufo/` for a working example.

If you're iterating on a character and would rather skip the BLE round-trip,
`tools/flash_character.py characters/bufo` stages it into `data/` and runs
`pio run -t uploadfs` directly over USB.

## The seven states

| State       | Trigger                     | Feel                        |
| ----------- | --------------------------- | --------------------------- |
| `sleep`     | bridge not connected        | eyes closed, slow breathing |
| `idle`      | connected, nothing urgent   | blinking, looking around    |
| `busy`      | sessions actively running   | sweating, working           |
| `attention` | approval pending            | alert, **LED blinks**       |
| `celebrate` | level up (every 50K tokens) | confetti, bouncing          |
| `dizzy`     | you shook the stick         | spiral eyes, wobbling       |
| `heart`     | approved in under 5s        | floating hearts             |

## Project layout

```
src/
  main.cpp       — loop, state machine, UI screens
  buddy.cpp      — ASCII species dispatch + render helpers
  buddies/       — one file per species, seven anim functions each
  ble_bridge.cpp — Nordic UART service, line-buffered TX/RX
  character.cpp  — GIF decode + render
  data.h         — wire protocol, JSON parse
  xfer.h         — folder push receiver
  stats.h        — NVS-backed stats, settings, owner, species choice
characters/      — example GIF character packs
tools/           — generators and converters
```

## Availability

The BLE API is only available when the desktop apps are in developer mode
(**Help → Troubleshooting → Enable Developer Mode**). It's intended for
makers and developers and isn't an officially supported product feature.
